---
allowed-tools: Read,Glob,Grep,Edit
description: Add a new notebook to registry.yaml
---

Add a new entry to `registry.yaml` for the notebook specified in the prompt above.

## Instructions

1. **Read the notebook** at the specified path to understand its content
2. **Check author exists** in `authors.yaml`:
   - Ask the user for the GitHub username of the notebook author
   - Read `authors.yaml` and check if that username exists as a key
   - If the author does NOT exist, ask the user for their details and add them to `authors.yaml`:
     - **name**: Full display name
     - **website**: GitHub profile URL or personal website
     - **avatar**: Use `https://github.com/<username>.png` as default
3. **Generate the registry entry** with these fields:

### Required Fields
- **title**: Extract from the notebook's first heading or create a concise, descriptive title
- **description**: Write a brief 1-2 sentence description summarizing what the notebook teaches
- **path**: The notebook path relative to the repository root
- **authors**: Use the GitHub username from step 2
- **date**: Use today's date in YYYY-MM-DD format
- **categories**: Select 1-2 appropriate categories from this list:
  - Agent Patterns
  - Claude Agent SDK
  - Cybersecurity
  - Evals
  - Fine-Tuning
  - Multimodal
  - Integrations
  - Observability
  - RAG & Retrieval
  - Responses
  - Skills
  - Thinking
  - Tools

### Style Guidelines
- Title should be concise but descriptive (see existing entries for examples)
- Description should be ~15-20 words, focusing on what the user will learn/build
- Choose categories that best match the notebook's primary focus

## Output

1. If author is new, show the proposed `authors.yaml` entry for review and add it after approval
2. Show the user the proposed `registry.yaml` entry for review
3. After user approval, use the Edit tool to append the entry to `registry.yaml`
4. Maintain alphabetical ordering by path within the file, or append to the end if unclear

## Example Entry Formats

### authors.yaml (only if new author)
```yaml
github-username:
  name: Full Name
  website: https://github.com/github-username
  avatar: https://github.com/github-username.png
```

### registry.yaml
```yaml
- title: Example Notebook Title
  description: Brief description of what this notebook covers and teaches users.
  path: category/notebook_name.ipynb
  authors:
  - github-username
  date: 'YYYY-MM-DD'
  categories:
  - Category Name
```
